Loading

A CLAUDE.md that follows

Lesson 27 min
Loading

A CLAUDE.md that follows

Here's a trap that catches almost everyone: your CLAUDE.md file keeps growing. You hit a problem, you add a rule. You hit another, you add another rule. Before long you've got one giant file, and Claude starts ignoring parts of it. That's not a bug in Claude. It's how the file works.

The key thing to understand is that CLAUDE.md is not enforced configuration. It's guidance. Every line competes with every other line for Claude's attention. The longer the file gets, the more it competes with itself, and the less reliably Claude follows any single rule. So the goal isn't to write down everything. The goal is to keep the file tight. The leaner the file, the more of it Claude actually follows.

First, ask if CLAUDE.md is even the right tool

Before you write a rule, ask whether it belongs in CLAUDE.md at all. Some rules are guidance, and some rules are hard lines that must never be crossed. Those are two different jobs.

Take a rule like "never push to main." If you put that in CLAUDE.md, you're hoping Claude reads it and respects it. Most of the time it will. But "most of the time" isn't good enough for something that dangerous. A hard rule like that belongs in a pre-tool-use hook instead.

The difference matters. A hook is code that runs before Claude takes an action, and it can actually block the action. So even if Claude does try to push to main, the hook stops it. That's real enforcement, not a polite request. Move your hard rules to hooks and let CLAUDE.md handle the softer conventions.

The four locations

CLAUDE.md isn't just one file sitting in your project. There are four places it can live, and Claude loads all of them together at launch. Nothing gets dropped, and they stack.

Here's what each one is for:

  • Managed policy — the org-level file your platform team controls. You can't exclude it, so org policy is always in play.
  • User — your personal preferences that follow you across every project on your machine.
  • Project — the file shared with your team, checked into the repo.
  • Local — ignored by git. Your personal notes for this one repository only.

That last one, local, is easy to overlook but really handy. Say you're refactoring off in your own branch and you want Claude to hold some architectural decisions in mind while you work. That doesn't belong in the shared project file where it'd affect your whole team. It goes in local, where it's just yours for this repo.

Split up a big file with imports

When your project file starts getting long, you can break it into pieces using the path-to-file import syntax. Instead of one wall of text, you point to other files:

@.claude/conventions/code-style.md
@.claude/conventions/testing.md
@.claude/conventions/workflow.md

This is great for organizing. But know exactly what it buys you, because it's easy to get the wrong idea. When Claude launches, it expands those imported files inline, right where you referenced them. So imports help you keep things tidy, but everything still loads up front. They do not reduce the amount of context Claude has to read. Use imports to organize, not to shrink the load.

Phrasing is what makes rules stick

Once you've decided a rule belongs in CLAUDE.md, whether Claude actually obeys it comes down to how you phrase it. Most rules fail because they're vague. Here's how to fix that.

Be specific and checkable

Don't write "follow best practices." Do you even know exactly what that means? If you can't check whether it was followed, neither can Claude. Compare these two:

  • Vague: "Follow best practices for API routes."
  • Specific: "Put new API routes in src/api/handlers, one per file."

The second one is explicit. You can look at the result and immediately tell if it was done right. That's the bar every rule should clear.

Name the replacement, don't just ban something

When you tell Claude not to do something, say what to do instead. Otherwise you've left the door open.

  • Leaves it open: "Don't use default exports." Okay, but then what?
  • Closes it: "Use named exports, not default exports."

The second version names the replacement, so there's nothing left to misinterpret.

Word it plainly instead of shouting

Words like "IMPORTANT" and "YOU MUST" rarely rescue a rule Claude keeps missing. Current models follow a plainly worded line, and piling on emphasis mostly makes Claude over-apply the rule. If a rule can't bend, make it a hook. If it's getting lost, make the file shorter.

Keep the file under revision

Your CLAUDE.md file is never finished. Treat it like living code that keeps getting edited.

When Claude does the wrong thing, don't just sigh and fix it by hand. Treat it as a bug report against your CLAUDE.md file. You can even tell Claude directly: "add that to the CLAUDE.md file," and it'll write the rule for you. That way the file gets better every time something goes wrong.

The bottom line

Treat your CLAUDE.md like production code. If you can't justify a line, delete it. To keep the file lean and followable:

  1. Move hard rules to hooks, where they're actually enforced.
  2. Organize long files with imports (just remember they don't reduce context).
  3. Make every rule specific and checkable, and name the replacement.
  4. Word rules plainly instead of adding emphasis.
  5. Keep revising the file whenever Claude gets something wrong.

The whole idea is simple. The leaner the file, the more of it Claude follows.