Claude Academy
Explore
Resources
Search
Loading
Explore
Resources
Courses
Quiz 1 of 1 · Claude Code in action
Course quiz
Academy
/
Courses
/
Claude Code in action
Claude Code in action
Course quiz
Quiz
3 min
Loading
Previous lesson
Plugins
Up next
Completion badge
Quiz 1 of 1 · Claude Code in action
Course quiz
Steer the work
Steering long sessions
Configure Claude
A CLAUDE.md that follows
Verification skills
Permission modes
Hooks
Automate repeat work
Scheduled tasks and headless
GitHub Actions and Code Review
Verify and share
Trust it: Verifying unsupervised runs
Plugins
Quiz
Course quiz
Quiz
Completion badge