Loading

GitHub Actions and Code Review

Lesson 76 min
Loading

GitHub Actions and Code Review

The best place to hand off repetitive work is the pull request. It's where review happens, where changes land, and where a lot of your busywork lives. Here are two ways to put Claude to work there, and they solve different problems. One is a managed service you turn on. The other is a GitHub Action you wire up yourself. Let's walk through both and figure out when to reach for each.

The managed path: Code Review

The simplest option is Code Review. It's an Anthropic-hosted service that reviews your pull requests through the Claude GitHub app. There's nothing for you to build or host. You turn it on, and it starts posting findings as inline comments right on the lines that matter.

An Owner of your Claude organization enables it from the Claude Code admin settings. You'll find a Code review section with an Allow code review switch that starts the setup.

From there the Owner installs the Claude GitHub app, picks which repos it watches, and decides when it runs. If the Owner isn't also an owner of the GitHub organization, one has to install and link the app first. You have a few choices for timing:

  • Once when a PR opens
  • On every push to the PR
  • Only when someone comments @claude review

Once it's on, everything runs on Anthropic's infrastructure. A set of review agents analyzes the diff against your full codebase, not just the changed lines in isolation. Then it posts findings as inline comments on the specific lines, tagged by severity, with a summary table in the check run.

Each finding lands as a comment from Claude, right on the line, with a clear explanation and a suggested fix.

The nice part is it deduplicates and ranks the findings. So instead of a wall of nitpicks, you read a handful of real issues worth your attention.

What Code Review will and won't do

A couple of things to keep in mind about the boundaries here:

  • It never approves or blocks the PR. The judgment call stays with a human. Claude flags things; you decide.
  • It doesn't push fixes. The service posts findings only.
  • It's available on Team and Enterprise plans.

Since the service only posts findings, acting on one is your move: fix the code and push. To check your fix before you push, run /code-review from your own terminal. It runs its own review of your diff, and its --fix flag applies that review's findings to your working tree.

The do-it-yourself path: the GitHub Action

Code Review handles review. When the job goes beyond review, you reach for the GitHub Action. This is for custom CI: implementing changes from a comment, running scheduled reports, anything you'd normally write a workflow for. It runs the agent on PR comments, scheduled jobs, and any GitHub event.

Setup starts inside Claude Code. Run the /install-github-app command. You'll need repo admin to do this. The slash command walks you through installing the GitHub app and setting the Anthropic API key secret on the repo.

The action itself is anthropics/claude-code-action@v1. Here are the inputs you'll actually use:

  • anthropic_api_key — required when the run calls the Claude API, unless you authenticate with claude_code_oauth_token (from a Claude subscription) or with workload identity federation (set up through a Claude Console service account, so no stored secret). Not used with the cloud providers below.
  • github_token — optional. Leave it out and the action authenticates as the Claude GitHub app you installed at setup. Pass a token only to override that.
  • trigger_phrase — what the action listens for in comments. Defaults to @claude.
  • use_bedrock / use_vertex / use_foundry — route the run through Amazon Bedrock, Google Cloud's Agent Platform, or Microsoft Foundry instead of the Claude API, signing in with your cloud account rather than an API key.
  • prompt — the instruction for an automated run. Set it and Claude runs on the event without waiting for a mention. Leave it out and the action waits for the trigger phrase.
  • claude_args — a string of CLI arguments passed straight through to Claude Code.

A workflow that responds to @claude

Drop a workflow into .github/workflows/claude.yaml and it listens for @claude on PR comments and issue comments. Here's the whole file. The id-token: write permission lets the action sign in as the Claude GitHub app:

yaml
name: Claude Code
on:
  issue_comment:
    types: [created]
  pull_request_review_comment:
    types: [created]
jobs:
  claude:
    if: contains(github.event.comment.body, '@claude')
    runs-on: ubuntu-latest
    permissions:
      contents: write
      pull-requests: write
      issues: write
      id-token: write
      actions: read
    steps:
      - uses: actions/checkout@v6
        with:
          fetch-depth: 1
      - uses: anthropics/claude-code-action@v1
        with:
          anthropic_api_key: ${{ secrets.ANTHROPIC_API_KEY }}
          claude_args: "--max-turns 5 --model claude-sonnet-5"

Now someone writes @claude implement the spec in the linked Linear issue on a pull request, and the action picks it up. Claude pushes commits and posts comments describing what it did.

A workflow that runs on a schedule

The same action works for a daily rollup. A cron trigger fires at, say, 9:00 UTC, the action runs your prompt, and you read the rollup in that run's log. A scheduled run doesn't post a comment on its own. You can also add a workflow_dispatch trigger so you can kick it off manually from the Actions tab:

yaml
name: Daily report
on:
  schedule:
    - cron: "0 9 * * *"
  workflow_dispatch:
jobs:
  report:
    runs-on: ubuntu-latest
    permissions:
      contents: read
      issues: read
      id-token: write
    steps:
      - uses: anthropics/claude-code-action@v1
        with:
          anthropic_api_key: ${{ secrets.ANTHROPIC_API_KEY }}
          prompt: "Generate a summary of yesterday's commits and open issues"
          claude_args: |
            --allowedTools "mcp__github__list_commits,mcp__github__list_issues"

When the action runs, you can watch it work through the steps in the Actions tab, just like any other GitHub workflow.

Tuning the run with claude_args

The claude_args line is where the fine-tuning happens. A few knobs worth knowing:

  • --max-turns 5 puts a hard cap on the agent loop, so it can't run forever.
  • Permission mode. For an unattended job you'll want it to not stop and ask, since there's no one there to answer.
  • Allowed tools. Give the job exactly what it needs and nothing more. For a report, that means read-only.

Which one should you use?

Here's the short version:

  • For PR reviews, take the managed path. Enable Code Review, let the GitHub app post inline findings, then fix the code and push.
  • Reach for the action when the job is more than review. Use /install-github-app for setup, one workflow for @claude mentions, one for cron, and all the tuning lives in claude_args.

Start with the managed service. Move to the action the moment you need Claude to actually do something in CI, not just comment on it.