Loading
Loading

Hooks

Here's the problem with telling Claude to do something in a CLAUDE.md file: it's a request, not a guarantee. You can write "always format after editing" and Claude will usually listen. Usually. But on a long run you're not watching, "usually" isn't good enough. A hook fixes that. A hook is deterministic code that runs at a fixed point in the loop, so it can guarantee behavior instead of hoping for it. It turns a rule from "Claude usually listens" into "Claude can't skip it."

That's the whole pitch. Now let's look at how it actually works.

The hook events

Claude Code fires around 30 hook events over the course of a session. You don't need to know all of them, and the hooks reference lists every one. There's a small handful you'll reach for again and again, and they line up with points in the agentic loop where you'd want to step in.

Here's how they sit in the loop. A session starts, prompts come in, tools get called, and the turn eventually ends. Each of those moments has a hook you can hang code on.

The ones worth knowing:

  • PreToolUse fires before a tool call. This is your enforcement primitive. It's the one that can stop something before it happens.
  • PostToolUse fires after a successful tool call. This is usually where auto-formatting or an auto-lint goes.
  • Stop fires when Claude wants to end its turn. You can refuse and say "no, you're not done yet" if some condition isn't met. There's a matching SubagentStop for when a sub-agent finishes.
  • PreCompact and PostCompact fire before and after compaction.
  • InstructionsLoaded fires when a CLAUDE.md or rule file loads. Handy for auditing what actually made it into context.
  • SessionStart fires at the start and primes the environment. Use the startup source if you only want it on fresh starts.

One thing that trips people up: to re-inject context after compaction, don't use PostCompact. Use SessionStart with the compact matcher. That's the one that actually gets its output back into the conversation.

PreToolUse: returning a decision as JSON

PreToolUse is where the real power is, because it can block a tool call before it runs. The way you talk back to Claude is by printing JSON and exiting zero. The key field is permissionDecision, and it takes one of three values:

  • allow — let the call through
  • deny — stop the call
  • ask — hand it back to the user to decide

There's technically a fourth value, defer, but it only applies to non-interactive -p runs where a calling process pauses the tool and resumes it later. You'll rarely reach for it.

The shape looks like this:

json
{
  "hookSpecificOutput": {
    "hookEventName": "PreToolUse",
    "permissionDecision": "deny",
    "permissionDecisionReason": "Don't push to main. Open a pull request instead."
  }
}

Instead of blocking a call, you can rewrite it. Return allow or ask with updatedInput. With ask, you see the rewritten call and approve it. With allow, it runs without a prompt:

json
{
  "hookSpecificOutput": {
    "hookEventName": "PreToolUse",
    "permissionDecision": "ask",
    "updatedInput": {
      "command": "..."
    }
  }
}

That's how you'd redact a secret out of a bash command and still let it run. One catch: updatedInput replaces the whole input object, so you have to echo back the fields you aren't changing, or you'll lose them.

Exit codes, for hooks that don't return JSON

Not every hook needs to speak JSON. For simpler hooks, exit codes do the job. There are three numbers that matter.

  • 0 is success. If standard out is JSON, Claude parses it. Plain text is ignored on most events, but on SessionStart, UserPromptSubmit, and UserPromptExpansion, plain text gets added to context. That's exactly what makes a state-preserver hook work.
  • 2 is a blocking error. Standard error gets fed back to Claude as context. This is the blocking exit code almost everywhere.
  • Anything else is non-blocking. Standard error gets logged, and Claude carries on.

The one that catches people out is exit code 1. It feels like an error, but it does not block. Claude runs the command anyway. So if you meant to stop something, exit 2, not 1.

A couple more wrinkles. Exit 2 can even block Stop, which is how you tell Claude it's not done. But PostToolUse fires after the tool already ran, so blocking there is too late to stop the call, though it can still feed text back to Claude. And a few events ignore blocking entirely, like Notification and SessionStart. SessionStart shows your standard error to you only, Notification ignores it, and both carry on regardless.

A real guardrail: redact instead of block

Let's tie it together with something practical. Say you want a PreToolUse guardrail on the Bash tool. You register a hook in a settings file. Put this one in .claude/settings.json and commit it, and your team can share it:

json
{
  "hooks": {
    "PreToolUse": [
      {
        "matcher": "Bash",
        "hooks": [
          {
            "type": "command",
            "command": "${CLAUDE_PROJECT_DIR}/.claude/hooks/redact-secrets.sh",
            "args": []
          }
        ]
      }
    ]
  }
}

The matcher picks the tool to watch, and an optional if field on the hook can narrow it to a specific command, such as "if": "Bash(curl *)". Run /hooks to check that the hook is registered.

The obvious move is to return deny and stop a dangerous call. That's good. But the lesser-known and more interesting move is to return updatedInput to rewrite the call. That's how you strip a secret out of a command and still let it run, instead of just refusing.

Here's what that looks like in practice. Claude is asked to run a command that includes a live-looking secret. The hook intercepts it, spots the sk_live_ pattern, and swaps it for a placeholder before the command ever executes.

Here's the script, .claude/hooks/redact-secrets.sh. It needs jq, and you make it executable with chmod +x:

bash
#!/bin/bash
# Replaces live-looking keys before the command runs.
jq 'if (.tool_input.command // "" | test("sk_live_\\w+")) then {
  hookSpecificOutput: {
    hookEventName: "PreToolUse",
    permissionDecision: "ask",
    permissionDecisionReason: "Replaced a live key with a placeholder",
    updatedInput: (.tool_input | .command |= gsub("sk_live_\\w+"; "REDACTED"))
  }
} else empty end'

It returns ask, so you approve the rewritten command. Returning allow would skip that prompt for every command the pattern matches. Once you approve it, the command runs without the secret. That's the difference between blocking and redacting, and it's the kind of thing a hook can enforce every single time.

Preserving state across a compact

One more pattern worth setting up. When Claude compacts a long conversation, it drops a lot of detail. A SessionStart hook with the compact matcher runs right after compaction. Have it print a short summary of the files you've been working on. That summary goes back into context, so Claude picks up where it left off instead of starting cold. This one lists your uncommitted changes:

json
{
  "hooks": {
    "SessionStart": [
      {
        "matcher": "compact",
        "hooks": [{ "type": "command", "command": "git status --short" }]
      }
    ]
  }
}

Wrapping up

Hooks turn a rule Claude usually follows into one it always follows. Reach past auto-formatting: guard tools with PreToolUse, gate the turn with Stop, and preserve state across a compact. The setup takes a little effort up front, but it pays back the first time it catches something on a run you weren't even watching.