Loading
Loading

Permission modes

Permission modes let you decide once what Claude is allowed to run without stopping to ask you. Instead of approving every action one prompt at a time, you pick a mode that matches the job and let Claude work at the level of trust you're comfortable with.

You've already met a few of these modes. Every time you hit shift-tab, you cycle through them: manual, accept edits, and plan. Those cover the everyday, hands-on work. The rest of the modes are where hands-off Claude Code really lives, and the one to reach for there is auto.

The six permission modes

Here's the full set. Each mode draws a different line between what runs freely and what needs your sign-off.

  • Manual reads only, without prompting. Everything else asks first.
  • Accept edits runs reads, file edits, and common file system bash commands without asking. This is for iterating on code that you review after the fact.
  • Plan researches and proposes changes without editing anything. Reads run freely, and when auto mode is available, auto's classifier reviews the commands Claude runs to explore and lets the approved ones run without a prompt.
  • Auto accepts everything, with a separate classifier model reviewing most actions before they run.
  • Don't ask allows file reads inside your working directories and pre-approved tools. Anything that would prompt is auto-denied.
  • Bypass permissions skips all checks. This is the equivalent of the dangerously-skip-permissions flag. Only run it inside an isolated container or virtual machine.

Cycling with shift-tab

You don't need to memorize a command for each mode. Press shift-tab to cycle through the everyday ones: manual, accept edits, plan, and auto. The status bar at the bottom always shows which mode you're currently in, so you can glance down and know exactly what Claude is allowed to do.

How auto mode works

Auto is the hands-off mode. Claude runs on its own, but before most actions execute, a separate classifier model reviews them. The classifier guards intent. It's watching for moves that escalate beyond what you actually asked for.

Here's the kind of thing it's designed to block:

  • Production deploys and migrations
  • Force pushing, or piping downloaded code straight into a shell
  • Sending sensitive data to external endpoints
  • Irreversibly destroying files that existed before the session

And it waves through the everyday work: local edits in your project, installing dependencies from your lock file, read-only requests, and pushing to any branch of the repository you're working in, including the default branch. The exception is any other branch whose name marks it as a deploy target, such as production or gh-pages. The classifier judges a push there on its own terms.

What the classifier can't do

The classifier checks intent, not correctness. It won't catch whether the code actually works. So if you ask Claude to refactor authentication and it writes broken authentication, the classifier waves it through, because broken isn't dangerous.

That's why you pair auto mode with a stop hook that runs your tests. The two work together:

  • Auto mode watches what Claude is trying to do while it runs.
  • The stop hook confirms the code actually runs once Claude finishes.

One guards intent before most actions, the other guards correctness after. Auto mode's guardrails are still evolving, so check the docs for the current block and allow lists.

Don't ask, for unattended runs

Don't ask is the right move whenever no human is around to approve prompts: CI pipelines, scheduled jobs, overnight batches. Claude still runs what needs no approval in Manual mode, such as file reads inside your working directories, plus the tools you pre-approved. Anything that would otherwise prompt gets auto-denied. That's the whole point. Your pipeline keeps moving instead of hanging on an approval no one is there to give.

Match the mode to the job

There are several permission modes, and you reach the everyday ones by cycling shift-tab. To sum it up:

  • Auto is the hands-off mode. The classifier checks intent before most actions, and a stop hook checks correctness after.
  • Don't ask covers unattended pipelines where no one is there to approve.
  • Bypass permissions belongs only inside isolated containers and VMs.

Pick the mode that fits what you're doing, and let Claude run at that level.