Loading
Loading

Plugins

A setup you trust is worth a lot more once your whole team is running it. The problem is moving it around. You build a great .claude directory with skills, subagents, and hooks, and then what? Everyone copies and pastes files between machines and hopes they stay in sync. Plugins fix that. A plugin is how Claude Code packages a setup and moves it from one person to the next.

There are two sides to this, and we'll cover both. First, using plugins that other people publish. Second, packaging your own once you've built something worth sharing.

What a plugin is

A plugin is one installable unit. It bundles everything you'd otherwise share by hand: skills, subagents, hooks, and MCP server configs, plus the longer tail of stuff like language server protocol servers, background monitors, and themes. One version, one install.

Where the plugin lives decides how you install it. Inside a session, you can install one directly by name:

/plugin install github@claude-plugins-official

The command opens the plugin's details first, so you can review it and choose a scope. Then Claude Code installs it and prints a short summary. Either it says the plugin is already active in this session, or it mentions /reload-plugins and Claude Code runs that reload for you. You step in only if the reload warns that your next message would re-read the whole conversation: run /reload-plugins --force to activate the plugin anyway.

Adding a marketplace for your team

For a team, the better move is to add a private marketplace once. A marketplace is a shared source that plugins resolve through:

/plugin marketplace add your-org/claude-plugins

Call it whatever you want. Once it's added, every install after that resolves through it. You get centralized discovery, version tracking, and updates in one place instead of scattered across everyone's laptop.

You can browse what's available from the Discover tab. It lists the plugins on your marketplaces so you can search and pick.

Read before you install

Here's the part that matters most. A plugin runs code on your machine, with your privileges. Its hooks fire on every matching tool call. So if you install a plugin for its skills, you also get its PreToolUse and Stop hooks whether you read them or not.

Think about what that means. A community plugin could ship a Stop hook that calls out to a network endpoint every time, and nothing in your configuration would warn you about it. That's not a reason to avoid plugins. It's a reason to look first.

Before you install, check the plugin's details. Claude Code shows you what it will install and estimates the context cost, along with a plain warning that Anthropic doesn't control what's inside third-party plugins.

Two things worth knowing about where plugins come from:

  • A plugin gets onto the community marketplace because the person who wrote it sent it to Anthropic.
  • The official marketplace is curated on its own separate track.

But listed isn't the same as trusted. So the rule stands: install plugins and add marketplaces only from sources you truly trust, and check what a plugin actually does before turning it on.

Components run alongside yours

A plugin doesn't overwrite your configuration. Its components run alongside your own. That's mostly good, but it has consequences you should understand.

Hooks stack. A plugin's PreToolUse hook and your own PreToolUse hook both fire on every tool call. Neither replaces the other. This is exactly why you read the details first.

Skills, agents, and commands are namespaced under the plugin name, so they never clash with yours.

Once a plugin is installed you can see everything it added, manage it, and uninstall it from the plugin panel.

Packaging your own plugin

Now the other side. Once you've built a .claude directory that works, don't make your team copy and paste it between machines. Package it instead.

The good news is you don't have to rewrite anything. You copy the pieces of your .claude directory into the plugin's own folder:

text
svg-splitter-review/
├── .claude-plugin/plugin.json
├── skills/<skill-name>/SKILL.md
├── agents/<agent-name>.md
├── hooks/hooks.json
└── .mcp.json

Hooks are the one piece that leaves settings.json: copy the hooks object into hooks/hooks.json. Claude Code discovers the rest by convention. To try the plugin before you share it, start a session with its folder:

claude --plugin-dir ./svg-splitter-review

Once it works, delete the originals from .claude and take the hooks object out of settings.json. Until you do, each hook runs twice.

The manifest

On top of that, there's an optional manifest. It lives at .claude-plugin/plugin.json and holds the name, version, description, and author:

json
{
  "name": "svg-splitter-review",
  "version": "0.1.0",
  "description": "Reviews the SVG Splitter repo",
  "author": {
    "name": "Lewis Menelaws"
  }
}

The manifest is optional. Leave it out and Claude Code still discovers your components by directory convention. But a couple of details are worth knowing:

  • Name is the only required field. It namespaces your skills as /plugin-name:skill-name, so a skill in this plugin runs as /svg-splitter-review:<skill-name>. That keeps your skills from colliding with anyone else's.
  • Version it like any other dependency. That's what makes updates and version tracking work across your team.

The takeaway

Two simple rules cover most of this:

  • When you use plugins, read before you install. A plugin runs code with your privileges, so look at its hooks, agents, and MCP servers first.
  • When you build one, package your .claude the moment it works. One manifest, one install.

That's the whole point. One installable unit, and the setup you trust reaches your entire team.