Loading

Scheduled tasks and headless

Lesson 67 min
Loading

Scheduled tasks and headless

Once you trust Claude to do a task, the next move is to stop doing it by hand. If it's the same prompt on a recurring trigger, you shouldn't have to sit there and kick it off yourself every time. This lesson covers two ways to hand that work off: cloud scheduled tasks (formerly called routines), where you build nothing, and headless mode, where you get full control from your own scripts.

Think of it as a spectrum. On one end you have cloud scheduled tasks that run on Anthropic's managed infrastructure. On the other end you have headless mode and the Agent SDK, which run Claude Code from your own code. Let's start with the end where you build the least.

Scheduled tasks: a saved prompt that runs in the cloud

A cloud scheduled task is the most direct way to automate repeat work. There's no script and no server. It bundles three things: a prompt, the repository it works on, and any connectors it needs. Then it runs that bundle in the cloud whenever it's triggered.

The key part is that the infrastructure is Anthropic's. There's no machine of yours staying on overnight, and there's no workflow file for you to maintain. You describe the job once and it just runs.

A scheduled task doesn't need a schedule. It can fire on a few kinds of triggers:

  • A cron schedule, like every morning at 9am.
  • An HTTP POST to its API endpoint, so your own code can kick it off.
  • A GitHub event, like a new pull request landing.

Anything that's the same prompt on a recurring trigger is a good fit. A morning dependency audit. A PR triager that fires when a new pull request comes in. A daily scan of your Sentry tickets to figure out what's most urgent.

Here's the mental model for what a scheduled task ties together: a prompt, the repo, connectors, and a trigger.

Two ways to create one

You can create a scheduled task from the web at claude.ai/code/routines. You give it a name, write the instructions describing what Claude should do in each session, pick a repository, and choose a trigger.

You can also create one from inside Claude Code without leaving your terminal. Just run the /schedule command and describe what you want in plain language, for example:

/schedule daily dependency audit at 9am

Same idea, either entry point. Pick whichever fits your flow.

Three things to know before you rely on cloud scheduled tasks

Before you lean on cloud scheduled tasks for anything important, keep these three limits in mind.

  • Cloud scheduled tasks are a research preview. Behavior and limits will keep moving, so don't be surprised if things change.
  • A recurring schedule runs at most hourly. If you need something more frequent, a cloud scheduled task isn't the tool.
  • Runs start from a fresh clone of your default branch and push to a claude/ branch, unless your prompt names another branch. When a GitHub pull request event triggers the run, the pull request's repository starts from the pull request's head commit instead, as long as it's the first repository in the scheduled task. To control which branches a run can push to, use branch protection rules or rulesets on GitHub. GitHub applies them to the GitHub access you connected, so a rule your access can bypass won't block the push.

Headless mode: when you need your own environment

Cloud scheduled tasks are great when the work can run on Anthropic's infrastructure. But sometimes the job needs your environment, or logic wrapped around the run. That's when you drop to headless mode, which the docs now call non-interactive mode.

The core of headless mode is the -p flag (short for --print). It runs Claude Code as a one-shot command with no interactive UI. It reads standard in and writes standard out, so it pipes like any other shell tool:

claude -p "summarize the changes in this diff"

One thing worth knowing: on its own, -p loads the same context an interactive session would, including hooks, skills, plugins, MCP servers, and the CLAUDE.md file. To skip all of that, add --bare, covered below.

Getting structured output back

Because headless mode pipes like any shell tool, you'll often want structured data back instead of prose. You can pair a JSON schema with the JSON output format, and Claude will constrain its output to match your schema.

The object that matches your schema lands in the structured_output field of the JSON response. So you can pull it out with a jq command and pipe it into a database or another script:

bash
claude -p "Extract the exported function names from src/core/style.js" \
  --output-format json \
  --json-schema '{"type":"object","properties":{"functions":{"type":"array","items":{"type":"string"}}},"required":["functions"]}' \
  | jq '.structured_output.functions'

That gives you a clean array you can hand to whatever comes next.

Multi-step automation with sessions

For work that happens across multiple steps, you don't have to cram everything into one command. Capture the session's ID from the JSON output and resume it later:

claude --resume "$(jq -r .session_id /tmp/plan.json)"

One script kicks off the work. Another resumes it later with full context. This is handy when the first pass produces a plan and a second pass carries it out.

Consistent runs for CI

When CI needs the same setup on every machine, there's a mode built for that.

The --bare flag skips auto-discovery of hooks, skills, plugins, MCP servers, and the CLAUDE.md file. You get Claude with the Bash, file read, and file edit tools, plus whatever you pass in with a flag like --settings or --mcp-config. So every machine starts from the same setup, and startup is faster. Bare mode doesn't use your subscription login, so set ANTHROPIC_API_KEY first.

The Agent SDK: Claude Code inside your own app

The last step on the spectrum is the Agent SDK. This gets you a library that embeds Claude Code inside your own TypeScript or Python applications.

Both languages expose a query function and the same primitives as the CLI. You pass a prompt plus options, like:

  • allowedTools to control what Claude can do,
  • a system prompt,
  • and a permission mode.

Then you iterate over the messages Claude streams back and handle them however your app needs. It's the same engine as the CLI, just callable from inside your product.

Which one should you reach for?

Here's the quick decision guide:

  • Cloud scheduled tasks are the default for repeat work. They run on Anthropic's infrastructure with nothing for you to host.
  • Headless mode with -p is for when the job needs your pipeline and you want to pipe data through a script.
  • --bare is for when CI needs the same setup on every machine.
  • The Agent SDK is for when the work belongs inside your own product.

Start with cloud scheduled tasks. Drop down the spectrum only when the job needs the extra control.