Loading

Steering long sessions

Lesson 16 min
Loading

Steering long sessions

Prompting Claude to knock out a quick task is easy. You ask, it works, you check the result. But long tasks are a different game. Refactoring across a dozen files or building out a new feature can take hours. And the more you have to steer Claude along the way, the longer it drags on.

The good news is that you have a lot of tools to help Claude during these long sessions. It really comes down to two habits: scope the work before Claude starts, and steer it while it runs. Let's walk through both.

Scope the work first with plan mode

Before Claude writes a single line, get it to lay out a plan. In plan mode, Claude is told to do its research without editing your source files. It reads the code, figures out what needs to change, and hands you a plan to review.

When you get that plan, actually read it. Don't skim it. The more thorough the plan, the fewer surprises you'll hit once Claude starts executing. If something's off or missing, just ask Claude to add it where you want. Iterating on a plan is much faster than letting Claude run and hoping for the best, then cleaning up the mess.

Steer while Claude works

Once Claude is running, you have a few ways to keep it pointed in the right direction. The first is compaction.

Compact

Compact summarizes your conversation, uses that summary as the new context, and deletes the old messages. This frees up your context window so Claude can keep going. The risk is that something important gets dropped in the summary, and Claude drifts off course.

So don't just run /compact on its own. Add instructions after the command to tell Claude how to summarize. For example, if you finished debugging a while back and now you only care about some API changes, say so:

/compact Focus on the --version flag implementation

Anything you write after the command shapes what the summary keeps. That's your steering wheel for context.

Rewind

When Claude heads down the wrong path, you don't have to prompt your way back out. Rewind takes you to your last checkpoint. Every user prompt creates a checkpoint you can revert to. To open the menu, double tap escape on an empty prompt.

From the rewind menu you get a few options:

  • Restore code and conversation - roll back both together.
  • Restore conversation - roll back just the chat.
  • Restore code - roll back just the files.
  • Summarize from here - summarizes everything after the checkpoint. Great if you had a side conversation and just want to free up some space.
  • Summarize up to here - summarizes everything before the checkpoint. Great when you had a long setup phase you want to compress, but you want to keep the implementation parts intact.

Let Claude run more autonomously

Everything so far assumes you're hands-on, watching and correcting. If you want something more autonomous, there's goal and loop.

Goal

Goal sets a completion condition. You describe what "done" looks like, and Claude keeps working across turns until a fast evaluator confirms those conditions are met. It won't just stop the first time it thinks it's finished.

For example:

/goal all tests in src/billing pass, and the type checker reports zero errors

To cancel it, run /goal clear. One important constraint: the evaluator only reads the transcript. So your condition has to be checkable from the output Claude actually produces, like the results of a test run.

Loop

Loop runs a prompt on an interval between turns, either fixed or self-paced. Use it to poll something external, like a CI run or a deploy, and act when the state changes.

To stop a self-paced loop while it waits for its next run, press escape. A loop on a fixed interval keeps running until you ask Claude to cancel it or seven days pass.

Run parallel work with worktrees

The steering metaphor so far assumes one steering wheel in one car. But when you're running multiple agents on the same codebase, you don't want two steering wheels in one car. That's unsafe. Two Claude sessions fighting over the same files leads to conflicts.

That's where worktrees come in. Instead of sessions stepping on each other, each one gets its own independent file tree. Start a session in a new worktree by giving the worktree a name:

claude --worktree feature-auth

Because each agent has its own tree, they can't clobber each other's changes. When a session exits, a clean worktree is removed automatically. If you named the session, Claude asks you first.

There's one helpful file to know about. A .worktreeinclude file at the repo root lists git-ignored files to copy into each worktree. This is useful for things like an environment variable file or a local config that you need in every worktree but don't want to commit to version control.

Putting it together

Handling long Claude Code sessions comes down to a handful of habits:

  1. Scope your work first, then steer.
  2. Direct your compaction so the summary keeps what matters.
  3. Use the rewind menu to course correct when Claude drifts.
  4. Set a goal when you can describe "done" better than you can describe the steps.
  5. Run parallel work in worktrees.

Do that, and you can trust a long run without babysitting every step of it.