Loading

Trust it: Verifying unsupervised runs

Lesson 85 min
Loading

Trust it: Verifying unsupervised runs

You handed Claude a task and let it run without watching every step. Now it says it's done. Before you ship that work, you need a way to check something you didn't even supervise. That check is what makes hands-off Claude Code safe to rely on.

The idea here is simple: verify in proportion to how much rope you gave the run. If you watched the messages scroll by in a short session, a quick glance is enough. But an unattended run, or a job that fired in continuous integration with nobody in the loop, needs a real check. No one saw what happened, so you have to reconstruct it after the fact.

Here's a way to picture it. The less you watched, the more you verify.

Keep unattended runs in auto mode

When a run goes unattended at work, keep it in auto mode rather than bypass permissions. In auto mode, the classifier still reviews most actions for danger. That's a safety net worth keeping.

But be clear about what that net does and doesn't do. The classifier never judges whether the code is actually correct. It only flags dangerous actions. So your verification bar stays exactly where it was. Set that bar based on how unsupervised the run was.

Start with the diff, not the summary

Don't start with Claude's summary of what it did. Start with the diff itself.

  1. Run /code-review to walk the changes and flag issues.
  2. Then put your own eyes on git diff.

The trap is a tidy summary that reads perfectly fine, while the actual diff touched a file you honestly didn't expect it to touch. The summary won't tell you that. The diff will.

So read what changed. Read the files that were part of the plan first, then look for anything outside it. A clean write-up is not proof of clean code.

Turn tests into a gate, not a promise

The real gate on an unsupervised run is whether the tests passed, and whether Claude actually ran them or only claimed that it did. Don't leave that to trust. Wire it as a hook so Claude can't skip it.

A couple of hooks do the job:

  • A stop hook that runs your tests and refuses to end the turn on a failure.
  • A post-tool-use hook that lints and type checks after every edit.

The key detail is the exit code. A hook that exits with exit 2 feeds the failure straight back to Claude. Claude reads that failure and fixes it without you asking. Best of all, the check fires on every run, whether or not you remember to ask for it.

Get a cold second opinion

The sub-agent code review you'd run before a pull request works here too. Point it at an unsupervised run.

Open a fresh session or sub-agent and have it review the changed code with no memory of how the code was built. Because it has no stake in the approach, it catches the things the original run talked itself past. A second reviewer with fresh eyes finds what the author rationalized away.

Putting it together

Make the check as serious as the run was unsupervised:

  • Read the diff yourself.
  • Turn the tests into a hook that gates the turn.
  • Verify headless runs by their JSON result and exit code.
  • Get a cold second opinion on anything that matters.

Do that, and "Claude did it while I wasn't looking" no longer takes faith.