Loading
Loading

Verification skills

As your project grows, you start noticing the same work happening over and over. You already know skills are a good way to automate repeated work. In this lesson we look at one specific job that skills are great for: verifying your own work. If there's one skill worth building first, this is it.

Why a verification skill is the one to build first

Think about how you normally check Claude's work. You ask it to refactor something, it finishes, and then you have to remember to double-check it. Maybe you ask it to run the tests. Maybe you read the diff yourself. The problem is that the checking depends on you remembering to ask for it. Skip that step once and bad code slips through.

A verification skill removes that dependency. Here's the shape of it. You ask Claude to refactor something. When it finishes, the change matches the skill's description, so the skill fires on its own. From there it:

  • Runs the test suite.
  • Reads the diff.
  • Checks that no test was weakened just to make things pass.
  • Reports pass or fail, with the evidence attached.

The whole flow runs without you asking. The description on the skill is what triggers it, and once triggered it walks the same steps every time.

Notice the last check in that chain. It's not enough to run the tests and see green. A test can be quietly loosened so it passes no matter what. So the skill reads the diff and confirms tests weren't weakened. "Done" isn't "the code looks right" from reading the diff alone. Done is the gates being run and observed, with the results stated explicitly.

This same shape carries any procedure your team repeats. A release checklist. A migration recipe. A pre-PR check. The rule of thumb: if you've typed the same multi-step instruction twice, that's a skill.

A skill folder can hold more than instructions

A skill isn't just a single SKILL.md file. The folder around it can carry other things, and this is what makes skills useful for verification.

  • Drop a reference.md next to SKILL.md for detailed material, then link to it from SKILL.md. Claude reads it only when it needs that depth. Your main file stays short.
  • Put scripts in the folder too. Claude executes them rather than loading their contents into context. That means a skill can carry its own tooling, like a check.sh that runs all the gates.

The takeaway: keep SKILL.md itself lean. Push the heavy material (the long explanations and the executable scripts) into side files. The lean file describes what to do. The side files hold the depth and the tools.

Which instruction surface owns which rule

By now you've got three places to put instructions, and it's easy to mix them up. Here's a quick way to keep them straight.

Conventions that apply all the time, things like naming rules or where files go, belong in your CLAUDE.md file. Procedures and reference material tied to a particular kind of task belong in a skill.

There's a third case. A rule that Claude must not be able to skip belongs in a hook, not in either of the above. That's because CLAUDE.md and skills are both instructions that Claude follows, while a hook is code that actually runs. If skipping the rule isn't acceptable, don't leave it up to instruction-following.

The recap

A skill is a folder with a SKILL.md inside it: a name, a description that triggers it, and the procedure itself. Only the descriptions load into context until a skill is needed, so there's little cost to packaging every procedure you repeat.

Start with verification. Build the skill, check it into your project's .claude/skills, and now the whole team inherits the same move. Everyone's work gets checked the same way, automatically, without anyone having to remember to ask.